# How to add skills support to your agent
Source: https://agentskills.io/client-implementation/adding-skills-support

A guide for adding Agent Skills support to an AI agent or development tool.

This guide walks through how to add Agent Skills support to an AI agent or development tool. It covers the full lifecycle: discovering skills, telling the model about them, loading their content into context, and keeping that content effective over time.

The core integration is the same regardless of your agent's architecture. The implementation details vary based on two factors:

* **Where do skills live?** A locally-running agent can scan the user's filesystem for skill directories. A cloud-hosted or sandboxed agent will need an alternative discovery mechanism — an API, a remote registry, or bundled assets.
* **How does the model access skill content?** If the model has file-reading capabilities, it can read `SKILL.md` files directly. Otherwise, you'll provide a dedicated tool or inject skill content into the prompt programmatically.

The guide notes where these differences matter. You don't need to support every scenario — follow the path that fits your agent.

**Prerequisites**: Familiarity with the [Agent Skills specification](/specification), which defines the `SKILL.md` file format, frontmatter fields, and directory conventions.

## The core principle: progressive disclosure

Every skills-compatible agent follows the same three-tier loading strategy:

| Tier | What's loaded | When | Token cost |
| - | - | - | - |
| 1. Catalog | Name + description | Session start | \~50-100 tokens per skill |
| 2. Instructions | Full `SKILL.md` body | When the skill is activated | \<5000 tokens (recommended) |
| 3. Resources | Scripts, references, assets | When the instructions reference them | Varies |

The model sees the catalog from the start, so it knows what skills are available. When it decides a skill is relevant, it loads the full instructions. If those instructions reference supporting files, the model loads them individually as needed.

This keeps the base context small while giving the model access to specialized knowledge on demand. An agent with 20 installed skills doesn't pay the token cost of 20 full instruction sets upfront — only the ones actually used in a given conversation.

## Step 1: Discover skills

At session startup, find all available skills and load their metadata.

### Where to scan

Which directories you scan depends on your agent's environment. Most locally-running agents scan at least two scopes:

* **Project-level** (relative to the working directory): Skills specific to a project or repository.
* **User-level** (relative to the home directory): Skills available across all projects for a given user.

Other scopes are possible too — for example, organization-wide skills deployed by an admin, or skills bundled with the agent itself. The right set of scopes depends on your agent's deployment model.

Within each scope, consider scanning both a **client-specific directory** and the **`.agents/skills/` convention**:

| Scope | Path | Purpose |
| - | - | - |
| Project | `<project>/.<your-client>/skills/` | Your client's native location |
| Project | `<project>/.agents/skills/` | Cross-client interoperability |
| User | `~/.<your-client>/skills/` | Your client's native location |
| User | `~/.agents/skills/` | Cross-client interoperability |

The `.agents/skills/` paths have emerged as a widely-adopted convention for cross-client skill sharing. While the Agent Skills specification does not mandate where skill directories live (it only defines what goes inside them), scanning `.agents/skills/` means skills installed by other compliant clients are automatically visible to yours, and vice versa.

> [!NOTE]
>
> Some implementations also scan `.claude/skills/` (both project-level and user-level) for pragmatic compatibility, since many existing skills are installed there. Other additional locations include ancestor directories up to the git root (useful for monorepos), [XDG](https://specifications.freedesktop.org/basedir-spec/latest/) config directories, and user-configured paths.

### What to scan for

Within each skills directory, look for **subdirectories containing a file named exactly `SKILL.md`**:

```
~/.agents/skills/
├── pdf-processing/
│   ├── SKILL.md          ← discovered
│   └── scripts/
│       └── extract.py
├── data-analysis/
│   └── SKILL.md          ← discovered
└── README.md             ← ignored (not a skill directory)
```

Practical scanning rules:

* Skip directories that won't contain skills, such as `.git/` and `node_modules/`
* Optionally respect `.gitignore` to avoid scanning build artifacts
* Set reasonable bounds (e.g., max depth of 4-6 levels, max 2000 directories) to prevent runaway scanning in large directory trees

### Handling name collisions

When two skills share the same `name`, apply a deterministic precedence rule.

The universal convention across existing implementations: **project-level skills override user-level skills.**

Within the same scope (e.g., two skills named `code-review` found under both `<project>/.agents/skills/` and `<project>/.<your-client>/skills/`), either first-found or last-found is acceptable — pick one and be consistent. Log a warning when a collision occurs so the user knows a skill was shadowed.

### Trust considerations

Project-level skills come from the repository being worked on, which may be untrusted (e.g., a freshly cloned open-source project). Consider gating project-level skill loading on a trust check — only load them if the user has marked the project folder as trusted. This prevents untrusted repositories from silently injecting instructions into the agent's context.

### Cloud-hosted and sandboxed agents

If your agent runs in a container or on a remote server, it won't have access to the user's local filesystem. Discovery needs to work differently depending on the skill scope:

* **Project-level skills** are often the easiest case. If the agent operates on a cloned repository (even inside a sandbox), project-level skills travel with the code and can be scanned from the repo's directory tree.
* **User-level and organization-level skills** don't exist in the sandbox. You'll need to provision them from an external source — for example, cloning a configuration repository, accepting skill URLs or packages through your agent's settings, or letting users upload skill directories through a web UI.
* **Built-in skills** can be packaged as static assets within the agent's deployment artifact, making them available in every session without external fetching.

Once skills are available to the agent, the rest of the lifecycle — parsing, disclosure, activation — works the same.

## Step 2: Parse `SKILL.md` files

For each discovered `SKILL.md`, extract the metadata and body content.

### Frontmatter extraction

A `SKILL.md` file has two parts: YAML frontmatter between `---` delimiters, and a markdown body after the closing delimiter. To parse:

1. Find the opening `---` at the start of the file and the closing `---` after it.
2. Parse the YAML block between them. Extract `name` and `description` (required), plus any optional fields.
3. Everything after the closing `---`, trimmed, is the skill's body content.

See the [specification](/specification) for the full set of frontmatter fields and their constraints.

### Handling malformed YAML

Skill files authored for other clients may contain technically invalid YAML that their parsers happen to accept. The most common issue is unquoted values containing colons:

```yaml theme={null}
# Technically invalid YAML — the colon breaks parsing
description: Use this skill when: the user asks about PDFs
```

Consider a fallback that wraps such values in quotes or converts them to YAML block scalars before retrying. This improves cross-client compatibility at minimal cost.

### Lenient validation

Warn on issues but still load the skill when possible:

* Name doesn't match the parent directory name → warn, load anyway
* Name exceeds 64 characters → warn, load anyway
* Description is missing or empty → skip the skill (a description is essential for disclosure), log the error
* YAML is completely unparseable → skip the skill, log the error

Record diagnostics so they can be surfaced to the user (in a debug command, log file, or UI), but don't block skill loading on cosmetic issues.

> [!NOTE]
>
> The [specification](/specification) defines strict constraints on the `name` field (matching the parent directory, character set, max length). The lenient approach above deliberately relaxes these to improve compatibility with skills authored for other clients.

### What to store

At minimum, each skill record needs three fields:

| Field | Description |
| - | - |
| `name` | From frontmatter |
| `description` | From frontmatter |
| `location` | Absolute path to the `SKILL.md` file |

Store these in an in-memory map keyed by `name` for fast lookup during activation.

You can also store the **body** (the markdown content after the frontmatter) at discovery time, or read it from `location` at activation time. Storing it makes activation faster; reading it at activation time uses less memory in aggregate and picks up changes to skill files between activations.

The skill's **base directory** (the parent directory of `location`) is needed later to resolve relative paths and enumerate bundled resources — derive it from `location` when needed.

## Step 3: Disclose available skills to the model

Tell the model what skills exist without loading their full content. This is [tier 1 of progressive disclosure](#the-core-principle-progressive-disclosure).

### Building the skill catalog

For each discovered skill, include `name`, `description`, and optionally `location` (the path to the `SKILL.md` file) in whatever structured format suits your stack — XML, JSON, or a bulleted list all work:

```xml theme={null}
<available_skills>
  <skill>
    <name>pdf-processing</name>
    <description>Extract PDF text, fill forms, merge files. Use when handling PDFs.</description>
    <location>/home/user/.agents/skills/pdf-processing/SKILL.md</location>
  </skill>
  <skill>
    <name>data-analysis</name>
    <description>Analyze datasets, generate charts, and create summary reports.</description>
    <location>/home/user/project/.agents/skills/data-analysis/SKILL.md</location>
  </skill>
</available_skills>
```

The `location` field serves two purposes: it enables file-read activation (see [Step 4](#step-4-activate-skills)), and it gives the model a base path for resolving relative references in the skill body (like `scripts/evaluate.py`). If your dedicated activation tool provides the skill directory path in its result (see [Structured wrapping](#structured-wrapping) in Step 4), you can omit `location` from the catalog. Otherwise, include it.

Each skill adds roughly 50-100 tokens to the catalog. Even with dozens of skills installed, the catalog remains compact.

### Where to place the catalog

Two approaches are common:

**System prompt section**: Add the catalog as a labeled section in the system prompt, preceded by brief instructions on how to use skills. This is the simplest approach and works with any model that has access to a file-reading tool.

**Tool description**: Embed the catalog in the description of a dedicated skill-activation tool (see [Step 4](#step-4-activate-skills)). This keeps the system prompt clean and naturally couples discovery with activation.

Both work. System prompt placement is simpler and more broadly compatible; tool description embedding is cleaner when you have a dedicated activation tool.

### Behavioral instructions

Include a short instruction block alongside the catalog telling the model how and when to use skills. The wording depends on which activation mechanism you support (see [Step 4](#step-4-activate-skills)):

**If the model activates skills by reading files:**

```
The following skills provide specialized instructions for specific tasks.
When a task matches a skill's description, use your file-read tool to load
the SKILL.md at the listed location before proceeding.
When a skill references relative paths, resolve them against the skill's
directory (the parent of SKILL.md) and use absolute paths in tool calls.
```

**If the model activates skills via a dedicated tool:**

```
The following skills provide specialized instructions for specific tasks.
When a task matches a skill's description, call the activate_skill tool
with the skill's name to load its full instructions.
```

Keep these instructions concise. The goal is to tell the model that skills exist and how to load them — the skill content itself provides the detailed instructions once loaded.

### Filtering

Some skills should be excluded from the catalog. Common reasons:

* The user has disabled the skill in settings
* A permission system denies access to the skill
* The skill has opted out of model-driven activation (e.g., via a `disable-model-invocation` flag)

**Hide filtered skills entirely** from the catalog rather than listing them and blocking at activation time. This prevents the model from wasting turns attempting to load skills it can't use.

### When no skills are available

If no skills are discovered, omit the catalog and behavioral instructions entirely. Don't show an empty `<available_skills/>` block or register a skill tool with no valid options — this would confuse the model.

## Step 4: Activate skills

When the model or user selects a skill, deliver the full instructions into the conversation context. This is [tier 2 of progressive disclosure](#the-core-principle-progressive-disclosure).

### Model-driven activation

Most implementations rely on the model's own judgment as the activation mechanism, rather than implementing harness-side trigger matching or keyword detection. The model reads the catalog (from [Step 3](#step-3-disclose-available-skills-to-the-model)), decides a skill is relevant to the current task, and loads it.

Two implementation patterns:

**File-read activation**: The model calls its standard file-read tool with the `SKILL.md` path from the catalog. No special infrastructure needed — the agent's existing file-reading capability is sufficient. The model receives the file content as a tool result. This is the simplest approach when the model has file access.

**Dedicated tool activation**: Register a tool (e.g., `activate_skill`) that takes a skill name and returns the content. This is required when the model can't read files directly, and optional (but useful) even when it can. Advantages over raw file reads:

* Control what content is returned — e.g., strip YAML frontmatter or preserve it (see [What the model receives](#what-the-model-receives) below)
* Wrap content in structured tags for identification during context management
* List bundled resources (e.g., `references/*`) alongside the instructions
* Enforce permissions or prompt for user consent
* Track activation for analytics

> [!TIP]
>
> If you use a dedicated activation tool, constrain the `name` parameter to the set of valid skill names (e.g., as an enum in the tool schema). This prevents the model from hallucinating nonexistent skill names. If no skills are available, don't register the tool at all.

### User-explicit activation

Users should also be able to activate skills directly, without waiting for the model to decide. The most common pattern is a **slash command or mention syntax** (`/skill-name` or `$skill-name`) that the harness intercepts. The specific syntax is up to you — the key idea is that the harness handles the lookup and injection, so the model receives skill content without needing to take an activation action itself.

An autocomplete widget (listing available skills as the user types) can also make this discoverable.

### What the model receives

When a skill is activated, the model receives the skill's instructions. Two options for what exactly that content looks like:

**Full file**: The model sees the entire `SKILL.md` including YAML frontmatter. This is the natural outcome with file-read activation, where the model reads the raw file. It's also a valid choice for dedicated tools. The frontmatter may contain fields useful at activation time — for example, [`compatibility`](/specification#compatibility-field) notes environment requirements that could inform how the model executes the skill's instructions.

**Body only (frontmatter stripped)**: The harness parses and removes the YAML frontmatter, returning only the markdown instructions. Among existing implementations with dedicated activation tools, most take this approach — stripping the frontmatter after extracting `name` and `description` during discovery.

Both approaches work in practice.

### Structured wrapping

If you use a dedicated activation tool, consider wrapping skill content in identifying tags. For example:

```xml theme={null}
<skill_content name="pdf-processing">
# PDF Processing

## When to use this skill
Use this skill when the user needs to work with PDF files...

[rest of SKILL.md body]

Skill directory: /home/user/.agents/skills/pdf-processing
Relative paths in this skill are relative to the skill directory.

<skill_resources>
  <file>scripts/extract.py</file>
  <file>scripts/merge.py</file>
  <file>references/pdf-spec-summary.md</file>
</skill_resources>
</skill_content>
```

This has practical benefits:

* The model can clearly distinguish skill instructions from other conversation content
* The harness can identify skill content during context compaction ([Step 5](#step-5-manage-skill-context-over-time))
* Bundled resources are surfaced to the model without being eagerly loaded

### Listing bundled resources

When a dedicated activation tool returns skill content, it can also enumerate supporting files (scripts, references, assets) in the skill directory — but it should **not eagerly read them**. The model loads specific files on demand using its file-read tools when the skill's instructions reference them.

For large skill directories, consider capping the listing and noting that it may be incomplete.

### Permission allowlisting

If your agent has a permission system that gates file access, **allowlist skill directories** so the model can read bundled resources without triggering user confirmation prompts. Without this, every reference to a bundled script or reference file results in a permission dialog, breaking the flow for skills that include resources beyond the `SKILL.md` itself.

## Step 5: Manage skill context over time

Once skill instructions are in the conversation context, keep them effective for the duration of the session.

### Protect skill content from context compaction

If your agent truncates or summarizes older messages when the context window fills up, **exempt skill content from pruning**. Skill instructions are durable behavioral guidance — losing them mid-conversation silently degrades the agent's performance without any visible error. The model continues operating but without the specialized instructions the skill provided.

Common approaches:

* Flag skill tool outputs as protected so the pruning algorithm skips them
* Use the [structured tags](#structured-wrapping) from Step 4 to identify skill content and preserve it during compaction

### Deduplicate activations

Consider tracking which skills have been activated in the current session. If the model (or user) attempts to load a skill that's already in context, you can skip the re-injection to avoid the same instructions appearing multiple times in the conversation.

### Subagent delegation (optional)

This is an advanced pattern only supported by some clients. Instead of injecting skill instructions into the main conversation, the skill is run in a **separate subagent session**. The subagent receives the skill instructions, performs the task, and returns a summary of its work to the main conversation.

This pattern is useful when a skill's workflow is complex enough to benefit from a dedicated, focused session.